22 min read

Agent implementation workflow

22 min read
31 min remaining

Successful agent implementation requires a defined, repeatable process built on the security architecture above. Each phase addresses specific security controls while mitigating the identified threats.

Phase 1: Identify requirements

Define what regulatory requirements you need to meet, what operational goals you're trying to accomplish, and what constraints you're working within. Get security, legal, compliance, and business stakeholders aligned before you build.

Phase 2: Manage supply chain risks

Supply chain integrity is a challenge across all forms of IT. When devices, services, and applications can be tampered with between source and consumer, threats can be introduced at any time. To mitigate this, component integrity must be verified and validated to be tamper-free.

AI Bill of Material (AI-BOM)

The AI-BOM concept extends software composition analysis to AI components, tracking model provenance, training dataset lineage, and fine-tuning parameters. OWASP's AI-BOM extends their CycloneDX ML-BOM and is available as a web tool (opens in new tab). Integrate an AI-BOM into existing supply chain security processes, treating model components with the same rigor applied to code dependencies.

If you're not running local LLMs, consider where you are getting your services. Anthropic was one of the first AI companies to achieve the ISO 42001 (opens in new tab) certification for responsible AI.

Evaluate dependency health automatically

Most software supply chains are mostly open source, and most open-source projects have no service-level agreement. OpenSSF Scorecard (opens in new tab) automatically scores every dependency on signals like branch protection, fuzzing coverage, signed releases, and maintainer activity. It runs in CI and helps identify unmaintained packages. Wire it in alongside your AI-BOM so model components and code dependencies carry the same risk signals.

Audit your dependency tree for redundancy

Most large codebases accumulate multiple libraries doing the same job (several HTTP clients, several JSON parsers), each adding attack surface for no functional gain. Point a frontier model at your lockfile and ask which dependencies overlap and what migration would look like — this is typically a one-hour exercise that surfaces consolidation worth doing.

Narrow remediation with reachability analysis

Evaluate the reachability of vulnerable code so you remediate the smallest set that actually matters. Combine this with continuous delivery pipelines that run regression tests on updates, so you can deploy patches quickly with confidence you haven't broken anything.

AI vendoring for small unmaintained dependencies

For small dependencies that score poorly on Scorecards and are not actively maintained, having a frontier model reimplement the subset of functionality you actually use is often safer than continuing to depend on them. Treat this as a standard response to an unhealthy dependency, not an exotic workaround.

Cryptographic signing

Sign models and software at every stage through production deployment. Signatures verified only at deployment might not catch subsequent tampering. Runtime verification confirms ongoing integrity.

Vendor assessments

Review security practices of tool providers before adoption. Assess update mechanisms for supply chain risk and consider provider incident history and vulnerability response capabilities. Validate components at runtime to detect post-deployment tampering. Your third-party risk management process should explicitly ask suppliers how they are preparing for AI-accelerated exploit timelines and whether they are scanning their own code.

This includes free and open source software (FOSS). Download the software, assess the code directly, and evaluate the provider. Does the provider have a large community, do they have a long history of support, etc.? While this doesn't mean that another submitter couldn't insert malware, it would indicate that the original author isn't directly an adversarial actor.

Phase 3: Define agent boundaries

Define exactly what each agent is allowed to do, when it should escalate to a human for approval, and the resulting blast radius should anything go wrong.

Assign a unique identity

Every agent instance needs a unique, cryptographically rooted identifier that persists across its actions. Without a distinct identity, correlating logs during an incident becomes guesswork. You can't determine which agent accessed a resource, triggered an error, or made a specific decision. Unique identifiers enable the traceability discussed earlier, allowing you to filter audit logs by agent, reconstruct action sequences, and attribute outcomes to specific instances when investigating anomalies or breaches.

Approved/prohibited actions

Document what actions are permitted or denied. Rather than leaving this implicit, write it down. An agent permitted to read customer records, summarize information, and draft responses has clear boundaries. An agent with vague permission to "help with customer service" does not.

You need to be able to implement this at a granular enforcement level. It's one thing to tell an agent "Don't do this", it's another to prohibit that action through permissions.

Escalation triggers

Escalation triggers identify what requires human review before proceeding. High-value transactions, access to sensitive data categories, or communications with external parties might all require approval. Define thresholds that balance security against operational efficiency.

Claude Code natively supports this with both settings.json (opens in new tab), via the "ask" parameter, as well as hooks (opens in new tab).

Scope limits / Least Agency

Scope limits constrain which systems, data, and resources the agent can access. Even within permitted actions, agents should access only the systems necessary for their function. A customer service agent doesn't need access to HR systems, even if the underlying service account technically permits it.

The best way to tackle this is to limit the access of accounts provided to agents. For example, if you are providing access to a database system via API using certificate-based authentication you would limit the access to read, unless the agent needed write access, and the read access would be limited to only the data necessary to perform its duties. Simply put, Least Agency and deny by default, at all times. If the agent were compromised or the credentials stolen, the blast radius would be severely limited.

Very important: each agent should have a unique ID and its own access credentials. If you break it into multiple agents and provide them all the same credentials, you have failed to compartmentalize the risk.

Identify the blast radius

With the approved actions, prohibited actions, escalation triggers, and scope limits in place, identify the effective blast radius. What could go wrong if the agent or system were compromised?

Apply the "impossible vs. tedious" test here. If your containment plan relies on friction — the attacker would have to make a lot of requests, or would have to bypass several rate limits — assume it will fail. If the current risk level is still unacceptable, adjust the previous settings to further restrict what the agent is capable of doing.

Phase 4: Defend against prompt injection

Just as it's necessary to implement input sanitization on traditional technologies like databases, we need to ensure that we control and clean information that is presented to our agents. Defenses must address both direct attacks through user input and indirect attacks through external data sources.

In addition to escalation triggers and scope limitations, input isolation, constitutional classifiers, and limiting attack surfaces greatly reduce the risks of prompt injections.

Input isolation

Input isolation treats all natural-language inputs as untrusted. User-provided text, uploaded documents, and retrieved content pass through validation before influencing agent behavior. Microsoft's Spotlighting technique reduces indirect injection attack success from over 50% to under 2% (opens in new tab) by clearly delimiting untrusted content.

Constitutional classifiers

Constitutional classifiers provide an additional detection layer. These AI-based systems scan prompts and responses for manipulation attempts. Anthropic's approach blocked 95% of jailbreak attempts (opens in new tab) in testing with minimal increase in over-refusal rates.

Limit attack surfaces

While a traditional security technique, reducing the attack surface is one of the most effective ways to mitigate prompt injection. Limit who or what can interact with the agentic system. If the system can be limited to trusted personnel and resources, the ability for a malicious actor to hijack your system will be severely limited.

Phase 5: Secure tool access

Tool access is one of the highest-risk surfaces in agentic deployments. When tool capabilities lack proper controls, a single compromised agent can cause widespread damage.

Tool allow-listing

Tool allow-listing restricts agents to approved tools. Rather than permitting any tool that becomes available, maintain explicit lists of permitted tools per agent function. Further, using our deny-by-default approach, reject invocations of unlisted tools.

This will take different forms depending on the agentic framework you are using — some require you to explicitly provide them to the agent in the first place, others will have them as a resource pool. Regardless of the method, you want to control this on two fronts. The first will be directly at the agent level, with implicit allow/deny permissions. The second will be outside the agent level, in case the agent or the agent environment is compromised. The easiest way to do this is to require authentication for tools: certificate-based authentication on an API interface, or short-lived tokens bound to the calling agent's identity. Static API keys are not acceptable for tool authentication, even at Foundation.

Capability restrictions

Limit what permitted tools can do. An email tool might be restricted to reading, with send capability requiring separate authorization. A database tool might permit queries but prohibit schema changes. In larger enterprise services, such as Active Directory, this typically takes the form of role-based access controls (RBAC) on the provisioned account.

Parameter validation

Validate tool call arguments before execution. Input validation applies to tool parameters just as it does to user input. Reject parameters that exceed expected ranges or contain suspicious content.

Parameter validation can, and should, happen on both the agent side and the tool side.

Sandbox execution

Sandboxed execution provides containment when tools behave unexpectedly. Container sandboxes and/or microVMs with restricted network access, limited file system mounts, and syscall filtering contain the impact of compromised tools.

Another consideration is rate limiting and spending controls to prevent resource exhaustion attacks. Where possible, implement circuit breakers that halt tool execution when usage exceeds defined thresholds, or if you have implemented Attribute-based Access Control (ABAC), where usage behavior deviates from approved baselines. Remember that rate limits are friction, not barriers: they buy time but do not stop a determined agentic attacker.

Approval escalation

Just like the escalation triggers discussed earlier, we apply the same controls to high-risk tool invocations, requiring them to pause for human review. Ensure you display clear descriptions of intended actions and log approval decisions. For later explainability and justification, you need to perform forensics.

Phase 6: Protect agent credentials

Credential protection prevents attackers from stealing or misusing agent authentication material. When agents share credentials or operate under generic service accounts, a single compromised credential grants attackers access to every system those agents can reach. A distinct identity for each agent, backed by cryptographic authentication and hardware-rooted wherever possible, contains the blast radius of credential theft while enabling granular access control and accurate audit trails.

Static API keys, embedded credentials, and shared service-account passwords are among the first things an attacker with model-assisted code analysis will find. Treat them as already-compromised.

Short-lived, identity-provider-issued credentials as baseline

Short-lived credentials limit the window of opportunity for credential theft. Tokens that expire in minutes rather than days reduce the value of stolen credentials. Automated refresh maintains operational continuity without long-lived secrets.

Where resources permit, implement certificate-based identity with a Certificate Authority that enrolls agents, issues short-lived certificates, and maintains Certificate Revocation Lists or OCSP responders for real-time validation. For organizations without PKI expertise, cloud-native managed identity services and secret management platforms like HashiCorp Vault provide automated credential rotation and centralized revocation without the operational overhead of running a certificate authority.

Hardware-bound credentials for production and sensitive workloads

For production systems and sensitive internal tools, credentials should be bound to attested hardware so that stolen credential material cannot be exported from a compromised host. This applies to calls between production services as well as to human-to-service calls. Phishing-resistant 2FA (FIDO2 or passkeys) should be the default wherever human authentication is in the loop; SMS-based codes do not meet the Foundation bar.

Credential isolation

Credential isolation ensures each agent instance has unique credentials. When agents share credentials, a single theft grants attackers the combined access of every agent using that secret, and revoking that credential disrupts all of them. Per-agent credentials contain this blast radius while enabling granular access control and accurate incident investigation. Credentials should never appear in code or configuration files; inject them at runtime from secrets management systems that log access and support emergency revocation.

Explicit trust boundaries

Multi-agent systems require explicit trust boundaries. Agents should verify the identity and authorization of other agents before accepting delegated tasks. Implement authorization checks at each step of multi-agent workflows, rather than trusting that the initiating agent had appropriate permissions. Where possible, log all inter-agent communications and flag unusual delegation patterns for review.

Just-in-time (JIT) access

Just-in-time access grants permissions only when needed and revokes them immediately after use. Rather than maintaining standing access, agents request credentials for specific operations, scoped to specific resources for defined durations. This approach limits exposure even if agent infrastructure is compromised: an attacker finds no cached credentials to steal. Token lifetimes should be measured in minutes rather than hours or days.

Attribute-based Access Control (ABAC)

Attribute-based access control (ABAC) evaluates multiple factors before granting access, such as: agent identity, resource sensitivity, requested action, time of day, source location, and current risk score. This context-aware approach enables policies like allowing read access to low-sensitivity data while requiring step-up authentication for sensitive records, or permitting routine queries while blocking bulk exports. ABAC policies adapt to circumstances without requiring new roles for every access pattern.

Phase 7: Safeguard agent memory

Memory protection prevents attackers from corrupting agent context or extracting sensitive information from memory stores. Unlike attacks targeting a single session, memory poisoning persists across interactions, influencing agent behavior long after the initial compromise. Effective protection requires isolation between users and sessions, integrity verification of stored content, and policies governing how long sensitive context persists.

Memory isolation

Memory isolation enforces strict boundaries between sessions and users. Without these boundaries, poisoned context from one conversation can influence future interactions, and a compromised session can access data from previous ones. Session isolation ensures that information from one conversation cannot affect another, limiting the persistence of any successful poisoning attempt.

Context integrity validation

Integrity checking validates persisted context before use. Cryptographic hashes detect unauthorized modification, while source attribution tracks where each memory element originated. Together, these enable organizations to identify tampering and quarantine memories derived from untrusted sources.

Implement integrity validation at every retrieval, not just at storage time. Tag each memory element with its source and the conditions under which it was added. Store hashes in tamper-resistant logs separate from the memory content itself. When validation fails, reject the suspect context and alert security teams rather than allowing potentially poisoned memories to proceed.

Context retention policies

Retention policies limit how long sensitive context persists. By applying time-to-live values and automatically expiring unverified memory, you'll prevent poisoned content from remaining active indefinitely. Shorter retention periods for high-risk context such as external inputs or unverified tool outputs reduce exposure without disrupting core operational data.

When poisoning is detected, recovery depends on preparation. Versioned memory stores enable rollback to known-good states, while quarantine procedures isolate suspected content for forensic analysis before deletion. Test rollback procedures before incidents occur, and define clear criteria for when full memory purging is warranted versus targeted remediation.

Additionally, checkpoints capture the state before each edit, enabling rollback to known-good states via the rewind feature (Esc+Esc or /rewind). You can restore code changes, conversation state, or both independently. For enterprise deployments, server-side retention defaults to 30 days. More information can be found at data usage (opens in new tab) and checkpointing (opens in new tab).

Phase 8: Measure what matters

When agentic systems operate as black boxes, you cannot determine whether they are delivering intended outcomes or have been compromised and are serving attacker objectives. Visibility is critical — not just seeing what agents do, but understanding why, and receiving that information quickly enough to act. These factors determine whether teams catch divergent behavior early or face catastrophic failure.

Dwell time and coverage

Instrument dwell time (anomaly occurrence to human awareness) and coverage (fraction of alerts investigated) before anything else. These are the two metrics AI automation has the greatest leverage to move, and they matter most when exploit windows shorten.

Explainability

Decision explainability asks whether you can trace any agent action back to its triggering input and explain why the agent chose that response. For regulated industries handling financial, health, or personal data, this explainability is not optional. It enables compliance demonstration, incident investigation, and customer trust.

Security teams should be able to answer: would we know within an hour if an agent went rogue? Can the team take time off without worrying about undetected agent misbehavior? If the answers are uncertain, the foundational controls need more work.

Behavior

Behavioral conformance tracks whether agent actions align with intended policies and expected patterns. Establish behavioral baselines during controlled deployment and measure drift over time. Key indicators include tool usage patterns, output characteristics, and decision distributions. An agent that suddenly favors different tools or produces outputs with changed characteristics warrants investigation, even if no single action triggers an alert.

Define acceptable variance thresholds and flag deviations for review. Continuous behavioral monitoring catches subtle compromises that evade rule-based detection, such as gradual drift from memory poisoning or slow-acting supply chain attacks.

Detection speed

Detection speed measures how quickly your team becomes aware when an agent behaves unexpectedly. The difference between minutes and days translates directly to damage contained. Target detection within an hour for critical systems. Measure from anomaly occurrence to human awareness.