6 min read

Defensive operations at the speed of autonomous threats

6 min read
9 min remaining

Securing the agents you deploy is half the work. The other half is running security operations fast enough to contend with attackers who are themselves AI-accelerated. When exploits appear within hours of a patch, response processes that take days are too slow. Agentic adversaries might attack hundreds or thousands of systems in the time required for a human to review a single alert.

The case for autonomous defense

Traditional security operations assume humans analyze alerts and decide on responses. That methodology struggles when attackers can probe defenses, adapt techniques, and exfiltrate data faster than analysts can respond. The answer is not to remove humans from the loop — it is to move humans off the bookkeeping and onto the decisions. Automate evidence collection, enrichment, correlation, and documentation. Keep humans on containment calls, disclosure calls, and customer-comms calls. Human decision speed during an incident should never be rate-limited on evidence collection or write-ups.

Put a model at the front of your alert queue

Every inbound alert should get an automated first-pass investigation before a human sees it. A triage agent with read-only access to your SIEM and a well-scoped set of query tools can direct analyst attention to the alerts that most need human judgement.

Practical start: pick one noisy rule with a known-high false positive rate. Wire a frontier model into its alert stream with read-only access to the underlying data, and have it produce a structured disposition for every firing. Measure agreement against a human reviewer for two weeks. If the agreement rate is tolerable, expand to the next rule. Do not try to automate the whole queue at once.

Agentic security orchestration

Today, Security Orchestration, Automation, and Response (SOAR) platforms enable security teams to integrate and coordinate separate security tools, automate repetitive tasks, and streamline incident and threat response workflows.

The next generation of SOAR is Agentic SOAR, which adds adaptive capabilities that respond to novel situations. This allows flexibility beyond existing playbooks and the adaptability to directly address malicious AI-driven attacks within seconds.

Response actions for suspicious traffic or behavior could include automated quarantine or isolation at the network or system level, dynamic access control adjustments at the user or resource level, session termination, and credential revocation — all executed through the identity-based isolation and short-lived-credential infrastructure built in Part III.

Map detection coverage against MITRE ATT&CK

MITRE ATT&CK (opens in new tab) provides a standard vocabulary of attacker techniques that most detection tools already use. Knowing which techniques you can detect, and which you can't, is more useful than a general goal to "improve detection." Prioritize coverage for lateral movement and credential access. These are where AI-accelerated attackers will get the most leverage from compromised agent identities.

Atomic Red Team (opens in new tab) is an open-source library of small, safe tests mapped to ATT&CK techniques; running a handful and checking which ones your existing logging actually detected is a one-afternoon exercise that produces a concrete coverage map.

Run a tabletop for five simultaneous incidents, not one

The standard tabletop exercise assumes one critical CVE with a working exploit hits on a Monday. Run the version where five hit in the same week. Intake, triage, and remediation tracking should scale accordingly — a workflow built around a spreadsheet and a weekly meeting will not keep up. Plan for an order-of-magnitude increase in finding volume and rehearse it before it happens.

Establish emergency change procedures in advance

A two-week change-approval cycle for production patches is itself a security risk. The same applies to emergency containment actions: taking a service offline, rotating a credential, blocking a network path. Decide in advance who can authorize these, how fast they can be authorized, and what evidence is required. Practice the authorization path so it is not improvised during an incident.

Trust through verification for defensive agents

Agentic SOAR capabilities are powerful, and their blast radius can be significant. The same Zero Trust principles outlined earlier need to be applied. Organizations should not blindly trust defensive automation any more than they trust other autonomous systems.

Verified integrity ensures agentic SOAR systems have not been compromised. Attackers who compromise defensive agents gain powerful capabilities. Defensive agents should run in hardened environments with strong integrity verification.

Limited blast radius constrains what defensive agents can do. Even trusted defensive systems should operate with least privilege. Automated response capabilities should be scoped to specific actions with clear boundaries.

Clear escalation paths ensure humans remain informed and in control. Automated responses should generate alerts for human review. High-impact responses should require human approval even when automated systems recommend them.

The monitoring and audit capabilities described earlier apply to defensive agents as well. Defensive agent actions should be logged, traced, and reviewed just like any other agent activity. This ensures accountability and enables improvement of defensive capabilities over time.