3 min read

From principles to practice

3 min read
3 min remaining

Agents face unique threats, different from traditional IT. Zero Trust provides the framework to address them.

Verify every agent action, grant minimum necessary permissions, contain damage when compromise occurs. Identity enables attribution and access control. Observability reveals what happened. Behavioral monitoring detects anomalies. Input and output controls prevent attacks at boundaries. Integrity protections enable recovery. Defensive operations move at the speed of the threat.

Skip one capability and attackers exploit the gap.

The three-tier framework accommodates different organizational needs. Start at the Foundation tier — but recognize that the Foundation floor has been raised in response to AI-accelerated offense: short-lived tokens, cryptographically rooted identity, identity-based isolation, and automated first-pass triage are now entry requirements, not aspirations. Progress systematically as deployments scale and risk increases. The tiers provide a roadmap, not a finish line. Threats evolve and controls must advance with them.

For regulated industries, HIPAA, FINRA, GDPR, FedRAMP, and the EU AI Act already impose requirements that align with Zero Trust. Adoption deadlines are approaching, and competitive pressure means agent deployments aren't slowing down.

For security leaders: the compliance deadlines are real, the threat landscape is moving, and retrofitting controls after an incident costs more than building them now. The framework in this document gives your team a concrete starting point. The organizations best positioned for this shift will not necessarily be the ones with the most advanced AI. They will be the ones whose fundamentals are strong enough that AI-assisted scanning finds fewer bugs in the first place, and whose agent deployments were architected for breach from day one. For broader org-wide readiness against AI-accelerated offense, check out our blog article, Preparing your security program for AI-accelerated offense (opens in new tab).

For architects and engineers: start at Foundation, validate your controls, and advance the tiers as your deployments scale. Treat the "impossible vs. tedious" test as a standing design review question. The threats will evolve. So should your defenses.