4 min read

Security considerations for autonomous systems

4 min read
63 min remaining

Agentic AI introduces capabilities that existing security models were not designed to address.

What makes agentic systems different

Traditional software executes predefined logic. Agentic AI systems operate differently. They execute multi-step operations with varying degrees of autonomy. This shift introduces several security considerations, including:

  • Agents execute operations without human initiation or approval at each step. An agent researching a topic might search the web, synthesize information, and produce a report without human review. This efficiency also means a manipulated agent can cause harm at machine speed.
  • Tool access allows agents to interact with APIs, databases, file systems, and external services. This includes Model Context Protocol (MCP), which standardizes how agents connect to these resources. A compromised MCP stack can lead to data theft, malicious code execution, and sabotage.
  • Making decisions requires agents to interpret instructions and choose how to accomplish goals. This introduces ambiguity attackers can exploit. An instruction that seems benign to humans might be interpreted by an agent in ways that enable very different outcomes.
  • Context persistence allows agents to maintain memory across sessions. Remembering previous interactions, learned preferences, and knowledge makes AI assistants more capable. It also creates new data protection needs.
  • Multi-agent coordination enables agents to communicate with other agents. These trust relationships let attackers compromise one agent and pivot through others, potentially reaching systems the initial target couldn't access directly.

Agentic security concepts

Extending cybersecurity to agentic systems requires some new terminology.

Blast radius

Blast radius measures the potential damage if something goes wrong. An agent with read-only access to a single database has a small blast radius; an agent with administrative access to cloud infrastructure has an enormous one. Security investment should match this exposure, and the "design for breach" posture means assuming at some point, every agent's blast radius will be tested.

Least agency

Least agency (opens in new tab), a new term coined by OWASP (opens in new tab), extends least privilege to agentic applications. Where least privilege constrains what users and systems can access, least agency goes further, restricting what each agent tool can do, how often, and where. In practice: a database tool gets read-only queries, an email summarizer gets no send/delete rights, an API gets minimal CRUD operations.

Regulated industries and compliance requirements

Healthcare, finance, government, and other regulated sectors face specific requirements that agentic AI deployments must also address. Zero Trust aligns with and enhances existing regulations. The governing bodies that oversee these compliance regulations will likely adopt Zero Trust and integrate it into existing requirements.

The United States, United Kingdom, and Australian governments have already published Zero Trust guidance, with the US requiring all federal agencies to adopt Zero Trust by 2027.

Government Zero Trust guidance by country
CountryOffice / Guidance
Australiahomeaffairs.gov.au Guiding principles of Zero Trust
United KingdomNCSC.gov.uk Introduction to Zero Trust
United StatesCISA.gov Zero Trust Maturity Model, NSA.gov Zero-Trust Implementation Guides (ZIGs), NIST.gov SP 800-207