3 min read

The principles behind Zero Trust

3 min read
66 min remaining

Zero Trust has roots stretching back to 1994, when Stephen Paul Marsh first formalized the concept in his doctoral thesis at the University of Stirling. The idea gained real momentum after high-profile breaches exposed the limits of perimeter-based security, pushing the industry to rethink its foundational assumptions.

That shift produced concrete guidance: NIST published SP 800-207 Zero Trust Architecture in 2020 (opens in new tab), and the National Security Agency (NSA) followed with its Zero Trust Implementation Guides (ZIGs) (opens in new tab) in 2026. Together, these frameworks codify a set of principles that redefine how organizations approach security.

Zero Trust replaces perimeter-based security with a simple premise: trust nothing, verify everything, assume breach has already occurred.

Three principles define the framework:

Never trust and always verify — Every access request undergoes authentication and authorization regardless of origin. A request from inside the corporate network receives the same scrutiny as one from an external IP address.

Assume breach — Design systems while expecting that compromise will occur. Rather than focusing on preventing intrusion, limit the damage an attacker can cause. Segment by identity, implement fine-grained access controls, and ensure that compromising one system doesn't grant access to others.

Least privilege — Grant only the minimum access necessary for a specific task. A database administrator doesn't need access to the email server. By constraining what each identity can access, organizations contain the blast radius of any single compromise.

A design test: impossible, not tedious

When you evaluate any control in this document, ask a single question: does this make the attack impossible, or just tedious? Mitigations whose value comes from friction rather than a hard barrier—including extra pivot hops, rate limits, non-standard ports, and SMS-based MFA—degrade significantly against an adversary that can grind through tedious steps at scale. Agentic attackers have unlimited patience and near-zero per-attempt cost.

The controls that survive this test share a pattern: hardware-bound credentials, expiring tokens, cryptographic identity, and network paths that do not exist rather than paths that are merely inconvenient. This test informs every tier recommendation in this document. When in doubt, prefer a control that removes a capability over a control that throttles it.